# 02 — Breakouts

**Pick a use case. Build an agent.**

Where the guided demo was a tour (flip a switch, watch what happens), the breakouts are Lego assembly. You get a box of pre-built components — tools, sub-agents — and you decide which to combine and how to instruct the result.

No code writing. Lots of prompt writing. Fast iteration.

---

## Pick a breakout

| Breakout | Use case | Good if you work on... |
|---|---|---|
| [**`00-warmup/`**](./00-warmup/) | Same briefing task from the demo — feel the transition | *(start here if new to breakouts)* |
| [**`chief-of-staff/`**](./chief-of-staff/) | Meeting prep, email drafting, exec briefings | Workflow automation, productivity, internal tools |
| [**`customer-support/`**](./customer-support/) | Ticket triage, KB-grounded responses, escalation judgment | Support, CX, customer-facing products |
| [**`sre-agent/`**](./sre-agent/) | Incident investigation, runbook execution, deploy correlation | Observability, infra, platform reliability |
| [**`account-intelligence/`**](./account-intelligence/) | Pre-renewal account review, churn risk detection | Sales ops, revenue, account management |
| [**`freeform/`**](./freeform/) | Blank canvas with the full component library | You have your own use case in mind |

---

## How it works

Every breakout has the same shape:

```
{breakout}/
├── config.py    ← YOU EDIT THIS. Component picks + system prompt.
├── run.py       ← Entry point. Don't touch.
├── README.md    ← Scenario, test prompts, what to try
└── data/        ← Mock JSON the tools read from
```

And every breakout uses the same shared framework in [`_shared/`](./_shared/).

**You edit `config.py`. You run `./workshop breakout <name>`. That's the loop.**

---

## What's in the toolbox

→ **See [`COMPONENTS.md`](./COMPONENTS.md) for the full reference** — every tool category, every sub-agent, what each needs.

Quick summary:

| | Options |
|---|---|
| **Tool categories** | `schedule` · `knowledge` · `support` · `ops` · `code` · `memory` |
| **Sub-agents** | `researcher` · `summarizer` · `classifier` · `verifier` · `writer` · `procedure_runner` |

---

## The iteration cycle

1. **Read your breakout's README** — understand the scenario and the mock data
2. **Run with the starting config** — see the baseline
3. **Change one thing in `config.py`** — add a sub-agent, tweak the prompt, remove a tool category
4. **Re-run** — did it get better or worse?
5. **Repeat** — most of your time should be on steps 3–4

Component selection usually stabilizes in the first 10 minutes. **Prompt tuning is where the real work is.**

---

## If you finish early

- **Go adversarial:** try to make your agent give a wrong answer. What prompt change would have prevented it?
- **Swap scenarios:** copy another breakout's `data/` into yours — does your prompt still hold up?
- **Extend the library:** see [`../extend/`](../extend/) for recipes on adding your own tools and breakouts
- **Understand the plumbing:** [`_shared/agent_base.py:_build_options()`](./_shared/agent_base.py) translates your config into SDK options. It's the same pattern as `01-guided-demo/agent.py:build_options()`. Compare them.
